---
name: analyze
description: Answer data questions -- from quick lookups to full analyses. Use when looking up a single metric, investigating what's driving a trend or drop, comparing segments over time, or preparing a formal data report for stakeholders.
argument-hint: "<question>"
---

# /analyze - Answer Data Questions

> If you see unfamiliar placeholders or need to check which tools are connected, see [CONNECTORS.md](../../CONNECTORS.md).

Answer a data question, from a quick lookup to a full analysis to a formal report.

## Usage

```
/analyze <natural language question>
```

## Workflow

### 1. Understand the Question

Parse the user's question and determine:

- **Complexity level**:
  - **Quick answer**: Single metric, simple filter, factual lookup (e.g., "How many users signed up last week?")
  - **Full analysis**: Multi-dimensional exploration, trend analysis, comparison (e.g., "What's driving the drop in conversion rate?")
  - **Formal report**: Comprehensive investigation with methodology, caveats, and recommendations (e.g., "Prepare a quarterly business review of our subscription metrics")
- **Data requirements**: Which tables, metrics, dimensions, and time ranges are needed
- **Output format**: Number, table, chart, narrative, or combination

### 2. Gather Data

**If a data warehouse MCP server is connected:**

1. Explore the schema to find relevant tables and columns
2. Write SQL query(ies) to extract the needed data
3. Execute the query and retrieve results
4. If the query fails, debug and retry (check column names, table references, syntax for the specific dialect)
5. If results look unexpected, run sanity checks before proceeding

**If no data warehouse is connected:**

1. Ask the user to provide data in one of these ways:
   - Paste query results directly
   - Upload a CSV or Excel file
   - Describe the schema so you can write queries for them to run
2. If writing queries for manual execution, use the `sql-queries` skill for dialect-specific best practices
3. Once data is provided, proceed with analysis

### 3. Analyze

- Calculate relevant metrics, aggregations, and comparisons
- Identify patterns, trends, outliers, and anomalies
- Compare across dimensions (time periods, segments, categories)
- For complex analyses, break the problem into sub-questions and address each

### 4. Validate Before Presenting

Before sharing results, run through validation checks:

- **Row count sanity**: Does the number of records make sense?
- **Null check**: Are there unexpected nulls that could skew results?
- **Magnitude check**: Are the numbers in a reasonable range?
- **Trend continuity**: Do time series have unexpected gaps?
- **Aggregation logic**: Do subtotals sum to totals correctly?

If any check raises concerns, investigate and note caveats.

### 5. Present Findings

**For quick answers:**
- State the answer directly with relevant context
- Include the query used (collapsed or in a code block) for reproducibility

**For full analyses:**
- Lead with the key finding or insight
- Support with data tables and/or visualizations
- Note methodology and any caveats
- Suggest follow-up questions

**For formal reports:**
- Executive summary with key takeaways
- Methodology section explaining approach and data sources
- Detailed findings with supporting evidence
- Caveats, limitations, and data quality notes
- Recommendations and suggested next steps

### 6. Visualize Where Helpful

When a chart would communicate results more effectively than a table:

- Use the `data-visualization` skill to select the right chart type
- Generate a Python visualization or build it into an HTML dashboard
- Follow visualization best practices for clarity and accuracy

## Examples

**Quick answer:**
```
/analyze How many new users signed up in December?
```

**Full analysis:**
```
/analyze What's causing the increase in support ticket volume over the past 3 months? Break down by category and priority.
```

**Formal report:**
```
/analyze Prepare a data quality assessment of our customer table -- completeness, consistency, and any issues we should address.
```

## Tips

- Be specific about time ranges, segments, or metrics when possible
- If you know the table names, mention them to speed up the process
- For complex questions, Claude may break them into multiple queries
- Results are always validated before presentation -- if something looks off, Claude will flag it
