---
name: build-dashboard
description: Build an interactive HTML dashboard with charts, filters, and tables. Use when creating an executive overview with KPI cards, turning query results into a shareable self-contained report, building a team monitoring snapshot, or needing multiple charts with filters in one browser-openable file.
argument-hint: "<description> [data source]"
---

# /build-dashboard - Build Interactive Dashboards

> If you see unfamiliar placeholders or need to check which tools are connected, see [CONNECTORS.md](../../CONNECTORS.md).

Build a self-contained interactive HTML dashboard with charts, filters, tables, and professional styling. Opens directly in a browser -- no server or dependencies required.

## Usage

```
/build-dashboard <description of dashboard> [data source]
```

## Workflow

### 1. Understand the Dashboard Requirements

Determine:

- **Purpose**: Executive overview, operational monitoring, deep-dive analysis, team reporting
- **Audience**: Who will use this dashboard?
- **Key metrics**: What numbers matter most?
- **Dimensions**: What should users be able to filter or slice by?
- **Data source**: Live query, pasted data, CSV file, or sample data

### 2. Gather the Data

**If data warehouse is connected:**
1. Query the necessary data
2. Embed the results as JSON within the HTML file

**If data is pasted or uploaded:**
1. Parse and clean the data
2. Embed as JSON in the dashboard

**If working from a description without data:**
1. Create a realistic sample dataset matching the described schema
2. Note in the dashboard that it uses sample data
3. Provide instructions for swapping in real data

### 3. Design the Dashboard Layout

Follow a standard dashboard layout pattern:

```
┌──────────────────────────────────────────────────┐
│  Dashboard Title                    [Filters ▼]  │
├────────────┬────────────┬────────────┬───────────┤
│  KPI Card  │  KPI Card  │  KPI Card  │ KPI Card  │
├────────────┴────────────┼────────────┴───────────┤
│                         │                        │
│    Primary Chart        │   Secondary Chart      │
│    (largest area)       │                        │
│                         │                        │
├─────────────────────────┴────────────────────────┤
│                                                  │
│    Detail Table (sortable, scrollable)           │
│                                                  │
└──────────────────────────────────────────────────┘
```

**Adapt the layout to the content:**
- 2-4 KPI cards at the top for headline numbers
- 1-3 charts in the middle section for trends and breakdowns
- Optional detail table at the bottom for drill-down data
- Filters in the header or sidebar depending on complexity

### 4. Build the HTML Dashboard

Generate a single self-contained HTML file using the base template below. The file includes:

**Structure (HTML):**
- Semantic HTML5 layout
- Responsive grid using CSS Grid or Flexbox
- Filter controls (dropdowns, date pickers, toggles)
- KPI cards with values and labels
- Chart containers
- Data table with sortable headers

**Styling (CSS):**
- Professional color scheme (clean whites, grays, with accent colors for data)
- Card-based layout with subtle shadows
- Consistent typography (system fonts for fast loading)
- Responsive design that works on different screen sizes
- Print-friendly styles

**Interactivity (JavaScript):**
- Chart.js for interactive charts (included via CDN)
- Filter dropdowns that update all charts and tables simultaneously
- Sortable table columns
- Hover tooltips on charts
- Number formatting (commas, currency, percentages)

**Data (embedded JSON):**
- All data embedded directly in the HTML as JavaScript variables
- No external data fetches required
- Dashboard works completely offline

### 5. Implement Chart Types

Use Chart.js for all charts. Common dashboard chart patterns:

- **Line chart**: Time series trends
- **Bar chart**: Category comparisons
- **Doughnut chart**: Composition (when <6 categories)
- **Stacked bar**: Composition over time
- **Mixed (bar + line)**: Volume with rate overlay

Use the Chart.js integration patterns below for each chart type.

### 6. Add Interactivity

Use the filter and interactivity implementation patterns below for dropdown filters, date range filters, combined filter logic, sortable tables, and chart updates.

### 7. Save and Open

1. Save the dashboard as an HTML file with a descriptive name (e.g., `sales_dashboard.html`)
2. Open it in the user's default browser
3. Confirm it renders correctly
4. Provide instructions for updating data or customizing

---

## Base Template

Every dashboard follows this structure:

```html
<!DOCTYPE html>
<html lang="en">
<head>
    <meta charset="UTF-8">
    <meta name="viewport" content="width=device-width, initial-scale=1.0">
    <title>Dashboard Title</title>
    <script src="https://cdn.jsdelivr.net/npm/chart.js@4.5.1" integrity="sha384-jb8JQMbMoBUzgWatfe6COACi2ljcDdZQ2OxczGA3bGNeWe+6DChMTBJemed7ZnvJ" crossorigin="anonymous"></script>
    <script src="https://cdn.jsdelivr.net/npm/chartjs-adapter-date-fns@3.0.0" integrity="sha384-cVMg8E3QFwTvGCDuK+ET4PD341jF3W8nO1auiXfuZNQkzbUUiBGLsIQUE+b1mxws" crossorigin="anonymous"></script>
    <style>
        /* Dashboard styles go here */
    </style>
</head>
<body>
    <div class="dashboard-container">
        <header class="dashboard-header">
            <h1>Dashboard Title</h1>
            <div class="filters">
                <!-- Filter controls -->
            </div>
        </header>

        <section class="kpi-row">
            <!-- KPI cards -->
        </section>

        <section class="chart-row">
            <!-- Chart containers -->
        </section>

        <section class="table-section">
            <!-- Data table -->
        </section>

        <footer class="dashboard-footer">
            <span>Data as of: <span id="data-date"></span></span>
        </footer>
    </div>

    <script>
        // Embedded data
        const DATA = [];

        // Dashboard logic
        class Dashboard {
            constructor(data) {
                this.rawData = data;
                this.filteredData = data;
                this.charts = {};
                this.init();
            }

            init() {
                this.setupFilters();
                this.renderKPIs();
                this.renderCharts();
                this.renderTable();
            }

            applyFilters() {
                // Filter logic
                this.filteredData = this.rawData.filter(row => {
                    // Apply each active filter
                    return true; // placeholder
                });
                this.renderKPIs();
                this.updateCharts();
                this.renderTable();
            }

            // ... methods for each section
        }

        const dashboard = new Dashboard(DATA);
    </script>
</body>
</html>
```

## KPI Card Pattern

```html
<div class="kpi-card">
    <div class="kpi-label">Total Revenue</div>
    <div class="kpi-value" id="kpi-revenue">$0</div>
    <div class="kpi-change positive" id="kpi-revenue-change">+0%</div>
</div>
```

```javascript
function renderKPI(elementId, value, previousValue, format = 'number') {
    const el = document.getElementById(elementId);
    const changeEl = document.getElementById(elementId + '-change');

    // Format the value
    el.textContent = formatValue(value, format);

    // Calculate and display change
    if (previousValue && previousValue !== 0) {
        const pctChange = ((value - previousValue) / previousValue) * 100;
        const sign = pctChange >= 0 ? '+' : '';
        changeEl.textContent = `${sign}${pctChange.toFixed(1)}% vs prior period`;
        changeEl.className = `kpi-change ${pctChange >= 0 ? 'positive' : 'negative'}`;
    }
}

function formatValue(value, format) {
    switch (format) {
        case 'currency':
            if (value >= 1e6) return `$${(value / 1e6).toFixed(1)}M`;
            if (value >= 1e3) return `$${(value / 1e3).toFixed(1)}K`;
            return `$${value.toFixed(0)}`;
        case 'percent':
            return `${value.toFixed(1)}%`;
        case 'number':
            if (value >= 1e6) return `${(value / 1e6).toFixed(1)}M`;
            if (value >= 1e3) return `${(value / 1e3).toFixed(1)}K`;
            return value.toLocaleString();
        default:
            return value.toString();
    }
}
```

## Chart.js Integration

### Chart Container Pattern

```html
<div class="chart-container">
    <h3 class="chart-title">Monthly Revenue Trend</h3>
    <canvas id="revenue-chart"></canvas>
</div>
```

### Line Chart

```javascript
function createLineChart(canvasId, labels, datasets) {
    const ctx = document.getElementById(canvasId).getContext('2d');
    return new Chart(ctx, {
        type: 'line',
        data: {
            labels: labels,
            datasets: datasets.map((ds, i) => ({
                label: ds.label,
                data: ds.data,
                borderColor: COLORS[i % COLORS.length],
                backgroundColor: COLORS[i % COLORS.length] + '20',
                borderWidth: 2,
                fill: ds.fill || false,
                tension: 0.3,
                pointRadius: 3,
                pointHoverRadius: 6,
            }))
        },
        options: {
            responsive: true,
            maintainAspectRatio: false,
            interaction: {
                mode: 'index',
                intersect: false,
            },
            plugins: {
                legend: {
                    position: 'top',
                    labels: { usePointStyle: true, padding: 20 }
                },
                tooltip: {
                    callbacks: {
                        label: function(context) {
                            return `${context.dataset.label}: ${formatValue(context.parsed.y, 'currency')}`;
                        }
                    }
                }
            },
            scales: {
                x: {
                    grid: { display: false }
                },
                y: {
                    beginAtZero: true,
                    ticks: {
                        callback: function(value) {
                            return formatValue(value, 'currency');
                        }
                    }
                }
            }
        }
    });
}
```

### Bar Chart

```javascript
function createBarChart(canvasId, labels, data, options = {}) {
    const ctx = document.getElementById(canvasId).getContext('2d');
    const isHorizontal = options.horizontal || labels.length > 8;

    return new Chart(ctx, {
        type: 'bar',
        data: {
            labels: labels,
            datasets: [{
                label: options.label || 'Value',
                data: data,
                backgroundColor: options.colors || COLORS.map(c => c + 'CC'),
                borderColor: options.colors || COLORS,
                borderWidth: 1,
                borderRadius: 4,
            }]
        },
        options: {
            responsive: true,
            maintainAspectRatio: false,
            indexAxis: isHorizontal ? 'y' : 'x',
            plugins: {
                legend: { display: false },
                tooltip: {
                    callbacks: {
                        label: function(context) {
                            return formatValue(context.parsed[isHorizontal ? 'x' : 'y'], options.format || 'number');
                        }
                    }
                }
            },
            scales: {
                x: {
                    beginAtZero: true,
                    grid: { display: isHorizontal },
                    ticks: isHorizontal ? {
                        callback: function(value) {
                            return formatValue(value, options.format || 'number');
                        }
                    } : {}
                },
                y: {
                    beginAtZero: !isHorizontal,
                    grid: { display: !isHorizontal },
                    ticks: !isHorizontal ? {
                        callback: function(value) {
                            return formatValue(value, options.format || 'number');
                        }
                    } : {}
                }
            }
        }
    });
}
```

### Doughnut Chart

```javascript
function createDoughnutChart(canvasId, labels, data) {
    const ctx = document.getElementById(canvasId).getContext('2d');
    return new Chart(ctx, {
        type: 'doughnut',
        data: {
            labels: labels,
            datasets: [{
                data: data,
                backgroundColor: COLORS.map(c => c + 'CC'),
                borderColor: '#ffffff',
                borderWidth: 2,
            }]
        },
        options: {
            responsive: true,
            maintainAspectRatio: false,
            cutout: '60%',
            plugins: {
                legend: {
                    position: 'right',
                    labels: { usePointStyle: true, padding: 15 }
                },
                tooltip: {
                    callbacks: {
                        label: function(context) {
                            const total = context.dataset.data.reduce((a, b) => a + b, 0);
                            const pct = ((context.parsed / total) * 100).toFixed(1);
                            return `${context.label}: ${formatValue(context.parsed, 'number')} (${pct}%)`;
                        }
                    }
                }
            }
        }
    });
}
```

### Updating Charts on Filter Change

```javascript
function updateChart(chart, newLabels, newData) {
    chart.data.labels = newLabels;

    if (Array.isArray(newData[0])) {
        // Multiple datasets
        newData.forEach((data, i) => {
            chart.data.datasets[i].data = data;
        });
    } else {
        chart.data.datasets[0].data = newData;
    }

    chart.update('none'); // 'none' disables animation for instant update
}
```

## Filter and Interactivity Implementation

### Dropdown Filter

```html
<div class="filter-group">
    <label for="filter-region">Region</label>
    <select id="filter-region" onchange="dashboard.applyFilters()">
        <option value="all">All Regions</option>
    </select>
</div>
```

```javascript
function populateFilter(selectId, data, field) {
    const select = document.getElementById(selectId);
    const values = [...new Set(data.map(d => d[field]))].sort();

    // Keep the "All" option, add unique values
    values.forEach(val => {
        const option = document.createElement('option');
        option.value = val;
        option.textContent = val;
        select.appendChild(option);
    });
}

function getFilterValue(selectId) {
    const val = document.getElementById(selectId).value;
    return val === 'all' ? null : val;
}
```

### Date Range Filter

```html
<div class="filter-group">
    <label>Date Range</label>
    <input type="date" id="filter-date-start" onchange="dashboard.applyFilters()">
    <span>to</span>
    <input type="date" id="filter-date-end" onchange="dashboard.applyFilters()">
</div>
```

```javascript
function filterByDateRange(data, dateField, startDate, endDate) {
    return data.filter(row => {
        const rowDate = new Date(row[dateField]);
        if (startDate && rowDate < new Date(startDate)) return false;
        if (endDate && rowDate > new Date(endDate)) return false;
        return true;
    });
}
```

### Combined Filter Logic

```javascript
applyFilters() {
    const region = getFilterValue('filter-region');
    const category = getFilterValue('filter-category');
    const startDate = document.getElementById('filter-date-start').value;
    const endDate = document.getElementById('filter-date-end').value;

    this.filteredData = this.rawData.filter(row => {
        if (region && row.region !== region) return false;
        if (category && row.category !== category) return false;
        if (startDate && row.date < startDate) return false;
        if (endDate && row.date > endDate) return false;
        return true;
    });

    this.renderKPIs();
    this.updateCharts();
    this.renderTable();
}
```

### Sortable Table

```javascript
function renderTable(containerId, data, columns) {
    const container = document.getElementById(containerId);
    let sortCol = null;
    let sortDir = 'desc';

    function render(sortedData) {
        let html = '<table class="data-table">';

        // Header
        html += '<thead><tr>';
        columns.forEach(col => {
            const arrow = sortCol === col.field
                ? (sortDir === 'asc' ? ' ▲' : ' ▼')
                : '';
            html += `<th onclick="sortTable('${col.field}')" style="cursor:pointer">${col.label}${arrow}</th>`;
        });
        html += '</tr></thead>';

        // Body
        html += '<tbody>';
        sortedData.forEach(row => {
            html += '<tr>';
            columns.forEach(col => {
                const value = col.format ? formatValue(row[col.field], col.format) : row[col.field];
                html += `<td>${value}</td>`;
            });
            html += '</tr>';
        });
        html += '</tbody></table>';

        container.innerHTML = html;
    }

    window.sortTable = function(field) {
        if (sortCol === field) {
            sortDir = sortDir === 'asc' ? 'desc' : 'asc';
        } else {
            sortCol = field;
            sortDir = 'desc';
        }
        const sorted = [...data].sort((a, b) => {
            const aVal = a[field], bVal = b[field];
            const cmp = aVal < bVal ? -1 : aVal > bVal ? 1 : 0;
            return sortDir === 'asc' ? cmp : -cmp;
        });
        render(sorted);
    };

    render(data);
}
```

## CSS Styling for Dashboards

### Color System

```css
:root {
    /* Background layers */
    --bg-primary: #f8f9fa;
    --bg-card: #ffffff;
    --bg-header: #1a1a2e;

    /* Text */
    --text-primary: #212529;
    --text-secondary: #6c757d;
    --text-on-dark: #ffffff;

    /* Accent colors for data */
    --color-1: #4C72B0;
    --color-2: #DD8452;
    --color-3: #55A868;
    --color-4: #C44E52;
    --color-5: #8172B3;
    --color-6: #937860;

    /* Status colors */
    --positive: #28a745;
    --negative: #dc3545;
    --neutral: #6c757d;

    /* Spacing */
    --gap: 16px;
    --radius: 8px;
}
```

### Layout

```css
* {
    margin: 0;
    padding: 0;
    box-sizing: border-box;
}

body {
    font-family: -apple-system, BlinkMacSystemFont, 'Segoe UI', Roboto, sans-serif;
    background: var(--bg-primary);
    color: var(--text-primary);
    line-height: 1.5;
}

.dashboard-container {
    max-width: 1400px;
    margin: 0 auto;
    padding: var(--gap);
}

.dashboard-header {
    background: var(--bg-header);
    color: var(--text-on-dark);
    padding: 20px 24px;
    border-radius: var(--radius);
    margin-bottom: var(--gap);
    display: flex;
    justify-content: space-between;
    align-items: center;
    flex-wrap: wrap;
    gap: 12px;
}

.dashboard-header h1 {
    font-size: 20px;
    font-weight: 600;
}
```

### KPI Cards

```css
.kpi-row {
    display: grid;
    grid-template-columns: repeat(auto-fit, minmax(200px, 1fr));
    gap: var(--gap);
    margin-bottom: var(--gap);
}

.kpi-card {
    background: var(--bg-card);
    border-radius: var(--radius);
    padding: 20px 24px;
    box-shadow: 0 1px 3px rgba(0, 0, 0, 0.08);
}

.kpi-label {
    font-size: 13px;
    color: var(--text-secondary);
    text-transform: uppercase;
    letter-spacing: 0.5px;
    margin-bottom: 4px;
}

.kpi-value {
    font-size: 28px;
    font-weight: 700;
    color: var(--text-primary);
    margin-bottom: 4px;
}

.kpi-change {
    font-size: 13px;
    font-weight: 500;
}

.kpi-change.positive { color: var(--positive); }
.kpi-change.negative { color: var(--negative); }
```

### Chart Containers

```css
.chart-row {
    display: grid;
    grid-template-columns: repeat(auto-fit, minmax(400px, 1fr));
    gap: var(--gap);
    margin-bottom: var(--gap);
}

.chart-container {
    background: var(--bg-card);
    border-radius: var(--radius);
    padding: 20px 24px;
    box-shadow: 0 1px 3px rgba(0, 0, 0, 0.08);
}

.chart-container h3 {
    font-size: 14px;
    font-weight: 600;
    color: var(--text-primary);
    margin-bottom: 16px;
}

.chart-container canvas {
    max-height: 300px;
}
```

### Filters

```css
.filters {
    display: flex;
    gap: 12px;
    align-items: center;
    flex-wrap: wrap;
}

.filter-group {
    display: flex;
    align-items: center;
    gap: 6px;
}

.filter-group label {
    font-size: 12px;
    color: rgba(255, 255, 255, 0.7);
}

.filter-group select,
.filter-group input[type="date"] {
    padding: 6px 10px;
    border: 1px solid rgba(255, 255, 255, 0.2);
    border-radius: 4px;
    background: rgba(255, 255, 255, 0.1);
    color: var(--text-on-dark);
    font-size: 13px;
}

.filter-group select option {
    background: var(--bg-header);
    color: var(--text-on-dark);
}
```

### Data Table

```css
.table-section {
    background: var(--bg-card);
    border-radius: var(--radius);
    padding: 20px 24px;
    box-shadow: 0 1px 3px rgba(0, 0, 0, 0.08);
    overflow-x: auto;
}

.data-table {
    width: 100%;
    border-collapse: collapse;
    font-size: 13px;
}

.data-table thead th {
    text-align: left;
    padding: 10px 12px;
    border-bottom: 2px solid #dee2e6;
    color: var(--text-secondary);
    font-weight: 600;
    font-size: 12px;
    text-transform: uppercase;
    letter-spacing: 0.5px;
    white-space: nowrap;
    user-select: none;
}

.data-table thead th:hover {
    color: var(--text-primary);
    background: #f8f9fa;
}

.data-table tbody td {
    padding: 10px 12px;
    border-bottom: 1px solid #f0f0f0;
}

.data-table tbody tr:hover {
    background: #f8f9fa;
}

.data-table tbody tr:last-child td {
    border-bottom: none;
}
```

### Responsive Design

```css
@media (max-width: 768px) {
    .dashboard-header {
        flex-direction: column;
        align-items: flex-start;
    }

    .kpi-row {
        grid-template-columns: repeat(2, 1fr);
    }

    .chart-row {
        grid-template-columns: 1fr;
    }

    .filters {
        flex-direction: column;
        align-items: flex-start;
    }
}

@media print {
    body { background: white; }
    .dashboard-container { max-width: none; }
    .filters { display: none; }
    .chart-container { break-inside: avoid; }
    .kpi-card { border: 1px solid #dee2e6; box-shadow: none; }
}
```

## Performance Considerations for Large Datasets

### Data Size Guidelines

| Data Size | Approach |
|---|---|
| <1,000 rows | Embed directly in HTML. Full interactivity. |
| 1,000 - 10,000 rows | Embed in HTML. May need to pre-aggregate for charts. |
| 10,000 - 100,000 rows | Pre-aggregate server-side. Embed only aggregated data. |
| >100,000 rows | Not suitable for client-side dashboard. Use a BI tool or paginate. |

### Pre-Aggregation Pattern

Instead of embedding raw data and aggregating in the browser:

```javascript
// DON'T: embed 50,000 raw rows
const RAW_DATA = [/* 50,000 rows */];

// DO: pre-aggregate before embedding
const CHART_DATA = {
    monthly_revenue: [
        { month: '2024-01', revenue: 150000, orders: 1200 },
        { month: '2024-02', revenue: 165000, orders: 1350 },
        // ... 12 rows instead of 50,000
    ],
    top_products: [
        { product: 'Widget A', revenue: 45000 },
        // ... 10 rows
    ],
    kpis: {
        total_revenue: 1980000,
        total_orders: 15600,
        avg_order_value: 127,
    }
};
```

### Chart Performance

- Limit line charts to <500 data points per series (downsample if needed)
- Limit bar charts to <50 categories
- For scatter plots, cap at 1,000 points (use sampling for larger datasets)
- Disable animations for dashboards with many charts: `animation: false` in Chart.js options
- Use `Chart.update('none')` instead of `Chart.update()` for filter-triggered updates

### DOM Performance

- Limit data tables to 100-200 visible rows. Add pagination for more.
- Use `requestAnimationFrame` for coordinated chart updates
- Avoid rebuilding the entire DOM on filter change -- update only changed elements

```javascript
// Efficient table pagination
function renderTablePage(data, page, pageSize = 50) {
    const start = page * pageSize;
    const end = Math.min(start + pageSize, data.length);
    const pageData = data.slice(start, end);
    // Render only pageData
    // Show pagination controls: "Showing 1-50 of 2,340"
}
```

## Examples

```
/build-dashboard Monthly sales dashboard with revenue trend, top products, and regional breakdown. Data is in the orders table.
```

```
/build-dashboard Here's our support ticket data [pastes CSV]. Build a dashboard showing volume by priority, response time trends, and resolution rates.
```

```
/build-dashboard Create a template executive dashboard for a SaaS company showing MRR, churn, new customers, and NPS. Use sample data.
```

## Tips

- Dashboards are fully self-contained HTML files -- share them with anyone by sending the file
- For real-time dashboards, consider connecting to a BI tool instead. These dashboards are point-in-time snapshots
- Request "dark mode" or "presentation mode" for different styling
- You can request a specific color scheme to match your brand
