---
name: data-visualization
description: Create effective data visualizations with Python (matplotlib, seaborn, plotly). Use when building charts, choosing the right chart type for a dataset, creating publication-quality figures, or applying design principles like accessibility and color theory.
user-invocable: false
---

# Data Visualization Skill

Chart selection guidance, Python visualization code patterns, design principles, and accessibility considerations for creating effective data visualizations.

## Chart Selection Guide

### Choose by Data Relationship

| What You're Showing | Best Chart | Alternatives |
|---|---|---|
| **Trend over time** | Line chart | Area chart (if showing cumulative or composition) |
| **Comparison across categories** | Vertical bar chart | Horizontal bar (many categories), lollipop chart |
| **Ranking** | Horizontal bar chart | Dot plot, slope chart (comparing two periods) |
| **Part-to-whole composition** | Stacked bar chart | Treemap (hierarchical), waffle chart |
| **Composition over time** | Stacked area chart | 100% stacked bar (for proportion focus) |
| **Distribution** | Histogram | Box plot (comparing groups), violin plot, strip plot |
| **Correlation (2 variables)** | Scatter plot | Bubble chart (add 3rd variable as size) |
| **Correlation (many variables)** | Heatmap (correlation matrix) | Pair plot |
| **Geographic patterns** | Choropleth map | Bubble map, hex map |
| **Flow / process** | Sankey diagram | Funnel chart (sequential stages) |
| **Relationship network** | Network graph | Chord diagram |
| **Performance vs. target** | Bullet chart | Gauge (single KPI only) |
| **Multiple KPIs at once** | Small multiples | Dashboard with separate charts |

### When NOT to Use Certain Charts

- **Pie charts**: Avoid unless <6 categories and exact proportions matter less than rough comparison. Humans are bad at comparing angles. Use bar charts instead.
- **3D charts**: Never. They distort perception and add no information.
- **Dual-axis charts**: Use cautiously. They can mislead by implying correlation. Clearly label both axes if used.
- **Stacked bar (many categories)**: Hard to compare middle segments. Use small multiples or grouped bars instead.
- **Donut charts**: Slightly better than pie charts but same fundamental issues. Use for single KPI display at most.

## Python Visualization Code Patterns

### Setup and Style

```python
import matplotlib.pyplot as plt
import matplotlib.ticker as mticker
import seaborn as sns
import pandas as pd
import numpy as np

# Professional style setup
plt.style.use('seaborn-v0_8-whitegrid')
plt.rcParams.update({
    'figure.figsize': (10, 6),
    'figure.dpi': 150,
    'font.size': 11,
    'axes.titlesize': 14,
    'axes.titleweight': 'bold',
    'axes.labelsize': 11,
    'xtick.labelsize': 10,
    'ytick.labelsize': 10,
    'legend.fontsize': 10,
    'figure.titlesize': 16,
})

# Colorblind-friendly palettes
PALETTE_CATEGORICAL = ['#4C72B0', '#DD8452', '#55A868', '#C44E52', '#8172B3', '#937860']
PALETTE_SEQUENTIAL = 'YlOrRd'
PALETTE_DIVERGING = 'RdBu_r'
```

### Line Chart (Time Series)

```python
fig, ax = plt.subplots(figsize=(10, 6))

for label, group in df.groupby('category'):
    ax.plot(group['date'], group['value'], label=label, linewidth=2)

ax.set_title('Metric Trend by Category', fontweight='bold')
ax.set_xlabel('Date')
ax.set_ylabel('Value')
ax.legend(loc='upper left', frameon=True)
ax.spines['top'].set_visible(False)
ax.spines['right'].set_visible(False)

# Format dates on x-axis
fig.autofmt_xdate()

plt.tight_layout()
plt.savefig('trend_chart.png', dpi=150, bbox_inches='tight')
```

### Bar Chart (Comparison)

```python
fig, ax = plt.subplots(figsize=(10, 6))

# Sort by value for easy reading
df_sorted = df.sort_values('metric', ascending=True)

bars = ax.barh(df_sorted['category'], df_sorted['metric'], color=PALETTE_CATEGORICAL[0])

# Add value labels
for bar in bars:
    width = bar.get_width()
    ax.text(width + 0.5, bar.get_y() + bar.get_height()/2,
            f'{width:,.0f}', ha='left', va='center', fontsize=10)

ax.set_title('Metric by Category (Ranked)', fontweight='bold')
ax.set_xlabel('Metric Value')
ax.spines['top'].set_visible(False)
ax.spines['right'].set_visible(False)

plt.tight_layout()
plt.savefig('bar_chart.png', dpi=150, bbox_inches='tight')
```

### Histogram (Distribution)

```python
fig, ax = plt.subplots(figsize=(10, 6))

ax.hist(df['value'], bins=30, color=PALETTE_CATEGORICAL[0], edgecolor='white', alpha=0.8)

# Add mean and median lines
mean_val = df['value'].mean()
median_val = df['value'].median()
ax.axvline(mean_val, color='red', linestyle='--', linewidth=1.5, label=f'Mean: {mean_val:,.1f}')
ax.axvline(median_val, color='green', linestyle='--', linewidth=1.5, label=f'Median: {median_val:,.1f}')

ax.set_title('Distribution of Values', fontweight='bold')
ax.set_xlabel('Value')
ax.set_ylabel('Frequency')
ax.legend()
ax.spines['top'].set_visible(False)
ax.spines['right'].set_visible(False)

plt.tight_layout()
plt.savefig('histogram.png', dpi=150, bbox_inches='tight')
```

### Heatmap

```python
fig, ax = plt.subplots(figsize=(10, 8))

# Pivot data for heatmap format
pivot = df.pivot_table(index='row_dim', columns='col_dim', values='metric', aggfunc='sum')

sns.heatmap(pivot, annot=True, fmt=',.0f', cmap='YlOrRd',
            linewidths=0.5, ax=ax, cbar_kws={'label': 'Metric Value'})

ax.set_title('Metric by Row Dimension and Column Dimension', fontweight='bold')
ax.set_xlabel('Column Dimension')
ax.set_ylabel('Row Dimension')

plt.tight_layout()
plt.savefig('heatmap.png', dpi=150, bbox_inches='tight')
```

### Small Multiples

```python
categories = df['category'].unique()
n_cats = len(categories)
n_cols = min(3, n_cats)
n_rows = (n_cats + n_cols - 1) // n_cols

fig, axes = plt.subplots(n_rows, n_cols, figsize=(5*n_cols, 4*n_rows), sharex=True, sharey=True)
axes = axes.flatten() if n_cats > 1 else [axes]

for i, cat in enumerate(categories):
    ax = axes[i]
    subset = df[df['category'] == cat]
    ax.plot(subset['date'], subset['value'], color=PALETTE_CATEGORICAL[i % len(PALETTE_CATEGORICAL)])
    ax.set_title(cat, fontsize=12)
    ax.spines['top'].set_visible(False)
    ax.spines['right'].set_visible(False)

# Hide empty subplots
for j in range(i+1, len(axes)):
    axes[j].set_visible(False)

fig.suptitle('Trends by Category', fontsize=14, fontweight='bold', y=1.02)
plt.tight_layout()
plt.savefig('small_multiples.png', dpi=150, bbox_inches='tight')
```

### Number Formatting Helpers

```python
def format_number(val, format_type='number'):
    """Format numbers for chart labels."""
    if format_type == 'currency':
        if abs(val) >= 1e9:
            return f'${val/1e9:.1f}B'
        elif abs(val) >= 1e6:
            return f'${val/1e6:.1f}M'
        elif abs(val) >= 1e3:
            return f'${val/1e3:.1f}K'
        else:
            return f'${val:,.0f}'
    elif format_type == 'percent':
        return f'{val:.1f}%'
    elif format_type == 'number':
        if abs(val) >= 1e9:
            return f'{val/1e9:.1f}B'
        elif abs(val) >= 1e6:
            return f'{val/1e6:.1f}M'
        elif abs(val) >= 1e3:
            return f'{val/1e3:.1f}K'
        else:
            return f'{val:,.0f}'
    return str(val)

# Usage with axis formatter
ax.yaxis.set_major_formatter(mticker.FuncFormatter(lambda x, p: format_number(x, 'currency')))
```

### Interactive Charts with Plotly

```python
import plotly.express as px
import plotly.graph_objects as go

# Simple interactive line chart
fig = px.line(df, x='date', y='value', color='category',
              title='Interactive Metric Trend',
              labels={'value': 'Metric Value', 'date': 'Date'})
fig.update_layout(hovermode='x unified')
fig.write_html('interactive_chart.html')
fig.show()

# Interactive scatter with hover data
fig = px.scatter(df, x='metric_a', y='metric_b', color='category',
                 size='size_metric', hover_data=['name', 'detail_field'],
                 title='Correlation Analysis')
fig.show()
```

## Design Principles

### Color

- **Use color purposefully**: Color should encode data, not decorate
- **Highlight the story**: Use a bright accent color for the key insight; grey everything else
- **Sequential data**: Use a single-hue gradient (light to dark) for ordered values
- **Diverging data**: Use a two-hue gradient with neutral midpoint for data with a meaningful center
- **Categorical data**: Use distinct hues, maximum 6-8 before it gets confusing
- **Avoid red/green only**: 8% of men are red-green colorblind. Use blue/orange as primary pair

### Typography

- **Title states the insight**: "Revenue grew 23% YoY" beats "Revenue by Month"
- **Subtitle adds context**: Date range, filters applied, data source
- **Axis labels are readable**: Never rotated 90 degrees if avoidable. Shorten or wrap instead
- **Data labels add precision**: Use on key points, not every single bar
- **Annotation highlights**: Call out specific points with text annotations

### Layout

- **Reduce chart junk**: Remove gridlines, borders, backgrounds that don't carry information
- **Sort meaningfully**: Categories sorted by value (not alphabetically) unless there's a natural order (months, stages)
- **Appropriate aspect ratio**: Time series wider than tall (3:1 to 2:1); comparisons can be squarer
- **White space is good**: Don't cram charts together. Give each visualization room to breathe

### Accuracy

- **Bar charts start at zero**: Always. A bar from 95 to 100 exaggerates a 5% difference
- **Line charts can have non-zero baselines**: When the range of variation is meaningful
- **Consistent scales across panels**: When comparing multiple charts, use the same axis range
- **Show uncertainty**: Error bars, confidence intervals, or ranges when data is uncertain
- **Label your axes**: Never make the reader guess what the numbers mean

## Accessibility Considerations

### Color Blindness

- Never rely on color alone to distinguish data series
- Add pattern fills, different line styles (solid, dashed, dotted), or direct labels
- Test with a colorblind simulator (e.g., Coblis, Sim Daltonism)
- Use the colorblind-friendly palette: `sns.color_palette("colorblind")`

### Screen Readers

- Include alt text describing the chart's key finding
- Provide a data table alternative alongside the visualization
- Use semantic titles and labels

### General Accessibility

- Sufficient contrast between data elements and background
- Text size minimum 10pt for labels, 12pt for titles
- Avoid conveying information only through spatial position (add labels)
- Consider printing: does the chart work in black and white?

### Accessibility Checklist

Before sharing a visualization:
- [ ] Chart works without color (patterns, labels, or line styles differentiate series)
- [ ] Text is readable at standard zoom level
- [ ] Title describes the insight, not just the data
- [ ] Axes are labeled with units
- [ ] Legend is clear and positioned without obscuring data
- [ ] Data source and date range are noted
