---
name: sql-queries
description: Write correct, performant SQL across all major data warehouse dialects (Snowflake, BigQuery, Databricks, PostgreSQL, etc.). Use when writing queries, optimizing slow SQL, translating between dialects, or building complex analytical queries with CTEs, window functions, or aggregations.
user-invocable: false
---

# SQL Queries Skill

Write correct, performant, readable SQL across all major data warehouse dialects.

## Dialect-Specific Reference

### PostgreSQL (including Aurora, RDS, Supabase, Neon)

**Date/time:**
```sql
-- Current date/time
CURRENT_DATE, CURRENT_TIMESTAMP, NOW()

-- Date arithmetic
date_column + INTERVAL '7 days'
date_column - INTERVAL '1 month'

-- Truncate to period
DATE_TRUNC('month', created_at)

-- Extract parts
EXTRACT(YEAR FROM created_at)
EXTRACT(DOW FROM created_at)  -- 0=Sunday

-- Format
TO_CHAR(created_at, 'YYYY-MM-DD')
```

**String functions:**
```sql
-- Concatenation
first_name || ' ' || last_name
CONCAT(first_name, ' ', last_name)

-- Pattern matching
column ILIKE '%pattern%'  -- case-insensitive
column ~ '^regex_pattern$'  -- regex

-- String manipulation
LEFT(str, n), RIGHT(str, n)
SPLIT_PART(str, delimiter, position)
REGEXP_REPLACE(str, pattern, replacement)
```

**Arrays and JSON:**
```sql
-- JSON access
data->>'key'  -- text
data->'nested'->'key'  -- json
data#>>'{path,to,key}'  -- nested text

-- Array operations
ARRAY_AGG(column)
ANY(array_column)
array_column @> ARRAY['value']
```

**Performance tips:**
- Use `EXPLAIN ANALYZE` to profile queries
- Create indexes on frequently filtered/joined columns
- Use `EXISTS` over `IN` for correlated subqueries
- Partial indexes for common filter conditions
- Use connection pooling for concurrent access

---

### Snowflake

**Date/time:**
```sql
-- Current date/time
CURRENT_DATE(), CURRENT_TIMESTAMP(), SYSDATE()

-- Date arithmetic
DATEADD(day, 7, date_column)
DATEDIFF(day, start_date, end_date)

-- Truncate to period
DATE_TRUNC('month', created_at)

-- Extract parts
YEAR(created_at), MONTH(created_at), DAY(created_at)
DAYOFWEEK(created_at)

-- Format
TO_CHAR(created_at, 'YYYY-MM-DD')
```

**String functions:**
```sql
-- Case-insensitive by default (depends on collation)
column ILIKE '%pattern%'
REGEXP_LIKE(column, 'pattern')

-- Parse JSON
column:key::string  -- dot notation for VARIANT
PARSE_JSON('{"key": "value"}')
GET_PATH(variant_col, 'path.to.key')

-- Flatten arrays/objects
SELECT f.value FROM table, LATERAL FLATTEN(input => array_col) f
```

**Semi-structured data:**
```sql
-- VARIANT type access
data:customer:name::STRING
data:items[0]:price::NUMBER

-- Flatten nested structures
SELECT
    t.id,
    item.value:name::STRING as item_name,
    item.value:qty::NUMBER as quantity
FROM my_table t,
LATERAL FLATTEN(input => t.data:items) item
```

**Performance tips:**
- Use clustering keys on large tables (not traditional indexes)
- Filter on clustering key columns for partition pruning
- Set appropriate warehouse size for query complexity
- Use `RESULT_SCAN(LAST_QUERY_ID())` to avoid re-running expensive queries
- Use transient tables for staging/temp data

---

### BigQuery (Google Cloud)

**Date/time:**
```sql
-- Current date/time
CURRENT_DATE(), CURRENT_TIMESTAMP()

-- Date arithmetic
DATE_ADD(date_column, INTERVAL 7 DAY)
DATE_SUB(date_column, INTERVAL 1 MONTH)
DATE_DIFF(end_date, start_date, DAY)
TIMESTAMP_DIFF(end_ts, start_ts, HOUR)

-- Truncate to period
DATE_TRUNC(created_at, MONTH)
TIMESTAMP_TRUNC(created_at, HOUR)

-- Extract parts
EXTRACT(YEAR FROM created_at)
EXTRACT(DAYOFWEEK FROM created_at)  -- 1=Sunday

-- Format
FORMAT_DATE('%Y-%m-%d', date_column)
FORMAT_TIMESTAMP('%Y-%m-%d %H:%M:%S', ts_column)
```

**String functions:**
```sql
-- No ILIKE, use LOWER()
LOWER(column) LIKE '%pattern%'
REGEXP_CONTAINS(column, r'pattern')
REGEXP_EXTRACT(column, r'pattern')

-- String manipulation
SPLIT(str, delimiter)  -- returns ARRAY
ARRAY_TO_STRING(array, delimiter)
```

**Arrays and structs:**
```sql
-- Array operations
ARRAY_AGG(column)
UNNEST(array_column)
ARRAY_LENGTH(array_column)
value IN UNNEST(array_column)

-- Struct access
struct_column.field_name
```

**Performance tips:**
- Always filter on partition columns (usually date) to reduce bytes scanned
- Use clustering for frequently filtered columns within partitions
- Use `APPROX_COUNT_DISTINCT()` for large-scale cardinality estimates
- Avoid `SELECT *` -- billing is per-byte scanned
- Use `DECLARE` and `SET` for parameterized scripts
- Preview query cost with dry run before executing large queries

---

### Redshift (Amazon)

**Date/time:**
```sql
-- Current date/time
CURRENT_DATE, GETDATE(), SYSDATE

-- Date arithmetic
DATEADD(day, 7, date_column)
DATEDIFF(day, start_date, end_date)

-- Truncate to period
DATE_TRUNC('month', created_at)

-- Extract parts
EXTRACT(YEAR FROM created_at)
DATE_PART('dow', created_at)
```

**String functions:**
```sql
-- Case-insensitive
column ILIKE '%pattern%'
REGEXP_INSTR(column, 'pattern') > 0

-- String manipulation
SPLIT_PART(str, delimiter, position)
LISTAGG(column, ', ') WITHIN GROUP (ORDER BY column)
```

**Performance tips:**
- Design distribution keys for collocated joins (DISTKEY)
- Use sort keys for frequently filtered columns (SORTKEY)
- Use `EXPLAIN` to check query plan
- Avoid cross-node data movement (watch for DS_BCAST and DS_DIST)
- `ANALYZE` and `VACUUM` regularly
- Use late-binding views for schema flexibility

---

### Databricks SQL

**Date/time:**
```sql
-- Current date/time
CURRENT_DATE(), CURRENT_TIMESTAMP()

-- Date arithmetic
DATE_ADD(date_column, 7)
DATEDIFF(end_date, start_date)
ADD_MONTHS(date_column, 1)

-- Truncate to period
DATE_TRUNC('MONTH', created_at)
TRUNC(date_column, 'MM')

-- Extract parts
YEAR(created_at), MONTH(created_at)
DAYOFWEEK(created_at)
```

**Delta Lake features:**
```sql
-- Time travel
SELECT * FROM my_table TIMESTAMP AS OF '2024-01-15'
SELECT * FROM my_table VERSION AS OF 42

-- Describe history
DESCRIBE HISTORY my_table

-- Merge (upsert)
MERGE INTO target USING source
ON target.id = source.id
WHEN MATCHED THEN UPDATE SET *
WHEN NOT MATCHED THEN INSERT *
```

**Performance tips:**
- Use Delta Lake's `OPTIMIZE` and `ZORDER` for query performance
- Leverage Photon engine for compute-intensive queries
- Use `CACHE TABLE` for frequently accessed datasets
- Partition by low-cardinality date columns

---

## Common SQL Patterns

### Window Functions

```sql
-- Ranking
ROW_NUMBER() OVER (PARTITION BY user_id ORDER BY created_at DESC)
RANK() OVER (PARTITION BY category ORDER BY revenue DESC)
DENSE_RANK() OVER (ORDER BY score DESC)

-- Running totals / moving averages
SUM(revenue) OVER (ORDER BY date_col ROWS BETWEEN UNBOUNDED PRECEDING AND CURRENT ROW) as running_total
AVG(revenue) OVER (ORDER BY date_col ROWS BETWEEN 6 PRECEDING AND CURRENT ROW) as moving_avg_7d

-- Lag / Lead
LAG(value, 1) OVER (PARTITION BY entity ORDER BY date_col) as prev_value
LEAD(value, 1) OVER (PARTITION BY entity ORDER BY date_col) as next_value

-- First / Last value
FIRST_VALUE(status) OVER (PARTITION BY user_id ORDER BY created_at ROWS BETWEEN UNBOUNDED PRECEDING AND UNBOUNDED FOLLOWING)
LAST_VALUE(status) OVER (PARTITION BY user_id ORDER BY created_at ROWS BETWEEN UNBOUNDED PRECEDING AND UNBOUNDED FOLLOWING)

-- Percent of total
revenue / SUM(revenue) OVER () as pct_of_total
revenue / SUM(revenue) OVER (PARTITION BY category) as pct_of_category
```

### CTEs for Readability

```sql
WITH
-- Step 1: Define the base population
base_users AS (
    SELECT user_id, created_at, plan_type
    FROM users
    WHERE created_at >= DATE '2024-01-01'
      AND status = 'active'
),

-- Step 2: Calculate user-level metrics
user_metrics AS (
    SELECT
        u.user_id,
        u.plan_type,
        COUNT(DISTINCT e.session_id) as session_count,
        SUM(e.revenue) as total_revenue
    FROM base_users u
    LEFT JOIN events e ON u.user_id = e.user_id
    GROUP BY u.user_id, u.plan_type
),

-- Step 3: Aggregate to summary level
summary AS (
    SELECT
        plan_type,
        COUNT(*) as user_count,
        AVG(session_count) as avg_sessions,
        SUM(total_revenue) as total_revenue
    FROM user_metrics
    GROUP BY plan_type
)

SELECT * FROM summary ORDER BY total_revenue DESC;
```

### Cohort Retention

```sql
WITH cohorts AS (
    SELECT
        user_id,
        DATE_TRUNC('month', first_activity_date) as cohort_month
    FROM users
),
activity AS (
    SELECT
        user_id,
        DATE_TRUNC('month', activity_date) as activity_month
    FROM user_activity
)
SELECT
    c.cohort_month,
    COUNT(DISTINCT c.user_id) as cohort_size,
    COUNT(DISTINCT CASE
        WHEN a.activity_month = c.cohort_month THEN a.user_id
    END) as month_0,
    COUNT(DISTINCT CASE
        WHEN a.activity_month = c.cohort_month + INTERVAL '1 month' THEN a.user_id
    END) as month_1,
    COUNT(DISTINCT CASE
        WHEN a.activity_month = c.cohort_month + INTERVAL '3 months' THEN a.user_id
    END) as month_3
FROM cohorts c
LEFT JOIN activity a ON c.user_id = a.user_id
GROUP BY c.cohort_month
ORDER BY c.cohort_month;
```

### Funnel Analysis

```sql
WITH funnel AS (
    SELECT
        user_id,
        MAX(CASE WHEN event = 'page_view' THEN 1 ELSE 0 END) as step_1_view,
        MAX(CASE WHEN event = 'signup_start' THEN 1 ELSE 0 END) as step_2_start,
        MAX(CASE WHEN event = 'signup_complete' THEN 1 ELSE 0 END) as step_3_complete,
        MAX(CASE WHEN event = 'first_purchase' THEN 1 ELSE 0 END) as step_4_purchase
    FROM events
    WHERE event_date >= CURRENT_DATE - INTERVAL '30 days'
    GROUP BY user_id
)
SELECT
    COUNT(*) as total_users,
    SUM(step_1_view) as viewed,
    SUM(step_2_start) as started_signup,
    SUM(step_3_complete) as completed_signup,
    SUM(step_4_purchase) as purchased,
    ROUND(100.0 * SUM(step_2_start) / NULLIF(SUM(step_1_view), 0), 1) as view_to_start_pct,
    ROUND(100.0 * SUM(step_3_complete) / NULLIF(SUM(step_2_start), 0), 1) as start_to_complete_pct,
    ROUND(100.0 * SUM(step_4_purchase) / NULLIF(SUM(step_3_complete), 0), 1) as complete_to_purchase_pct
FROM funnel;
```

### Deduplication

```sql
-- Keep the most recent record per key
WITH ranked AS (
    SELECT
        *,
        ROW_NUMBER() OVER (
            PARTITION BY entity_id
            ORDER BY updated_at DESC
        ) as rn
    FROM source_table
)
SELECT * FROM ranked WHERE rn = 1;
```

## Error Handling and Debugging

When a query fails:

1. **Syntax errors**: Check for dialect-specific syntax (e.g., `ILIKE` not available in BigQuery, `SAFE_DIVIDE` only in BigQuery)
2. **Column not found**: Verify column names against schema -- check for typos, case sensitivity (PostgreSQL is case-sensitive for quoted identifiers)
3. **Type mismatches**: Cast explicitly when comparing different types (`CAST(col AS DATE)`, `col::DATE`)
4. **Division by zero**: Use `NULLIF(denominator, 0)` or dialect-specific safe division
5. **Ambiguous columns**: Always qualify column names with table alias in JOINs
6. **Group by errors**: All non-aggregated columns must be in GROUP BY (except in BigQuery which allows grouping by alias)
