---
name: write-query
description: Write optimized SQL for your dialect with best practices. Use when translating a natural-language data need into SQL, building a multi-CTE query with joins and aggregations, optimizing a query against a large partitioned table, or getting dialect-specific syntax for Snowflake, BigQuery, Postgres, etc.
argument-hint: "<description of what data you need>"
---

# /write-query - Write Optimized SQL

> If you see unfamiliar placeholders or need to check which tools are connected, see [CONNECTORS.md](../../CONNECTORS.md).

Write a SQL query from a natural language description, optimized for your specific SQL dialect and following best practices.

## Usage

```
/write-query <description of what data you need>
```

## Workflow

### 1. Understand the Request

Parse the user's description to identify:

- **Output columns**: What fields should the result include?
- **Filters**: What conditions limit the data (time ranges, segments, statuses)?
- **Aggregations**: Are there GROUP BY operations, counts, sums, averages?
- **Joins**: Does this require combining multiple tables?
- **Ordering**: How should results be sorted?
- **Limits**: Is there a top-N or sample requirement?

### 2. Determine SQL Dialect

If the user's SQL dialect is not already known, ask which they use:

- **PostgreSQL** (including Aurora, RDS, Supabase, Neon)
- **Snowflake**
- **BigQuery** (Google Cloud)
- **Redshift** (Amazon)
- **Databricks SQL**
- **MySQL** (including Aurora MySQL, PlanetScale)
- **SQL Server** (Microsoft)
- **DuckDB**
- **SQLite**
- **Other** (ask for specifics)

Remember the dialect for future queries in the same session.

### 3. Discover Schema (If Warehouse Connected)

If a data warehouse MCP server is connected:

1. Search for relevant tables based on the user's description
2. Inspect column names, types, and relationships
3. Check for partitioning or clustering keys that affect performance
4. Look for pre-built views or materialized views that might simplify the query

### 4. Write the Query

Follow these best practices:

**Structure:**
- Use CTEs (WITH clauses) for readability when queries have multiple logical steps
- One CTE per logical transformation or data source
- Name CTEs descriptively (e.g., `daily_signups`, `active_users`, `revenue_by_product`)

**Performance:**
- Never use `SELECT *` in production queries -- specify only needed columns
- Filter early (push WHERE clauses as close to the base tables as possible)
- Use partition filters when available (especially date partitions)
- Prefer `EXISTS` over `IN` for subqueries with large result sets
- Use appropriate JOIN types (don't use LEFT JOIN when INNER JOIN is correct)
- Avoid correlated subqueries when a JOIN or window function works
- Be mindful of exploding joins (many-to-many)

**Readability:**
- Add comments explaining the "why" for non-obvious logic
- Use consistent indentation and formatting
- Alias tables with meaningful short names (not just `a`, `b`, `c`)
- Put each major clause on its own line

**Dialect-specific optimizations:**
- Apply dialect-specific syntax and functions (see `sql-queries` skill for details)
- Use dialect-appropriate date functions, string functions, and window syntax
- Note any dialect-specific performance features (e.g., Snowflake clustering, BigQuery partitioning)

### 5. Present the Query

Provide:

1. **The complete query** in a SQL code block with syntax highlighting
2. **Brief explanation** of what each CTE or section does
3. **Performance notes** if relevant (expected cost, partition usage, potential bottlenecks)
4. **Modification suggestions** -- how to adjust for common variations (different time range, different granularity, additional filters)

### 6. Offer to Execute

If a data warehouse is connected, offer to run the query and analyze the results. If the user wants to run it themselves, the query is ready to copy-paste.

## Examples

**Simple aggregation:**
```
/write-query Count of orders by status for the last 30 days
```

**Complex analysis:**
```
/write-query Cohort retention analysis -- group users by their signup month, then show what percentage are still active (had at least one event) at 1, 3, 6, and 12 months after signup
```

**Performance-critical:**
```
/write-query We have a 500M row events table partitioned by date. Find the top 100 users by event count in the last 7 days with their most recent event type.
```

## Tips

- Mention your SQL dialect upfront to get the right syntax immediately
- If you know the table names, include them -- otherwise Claude will help you find them
- Specify if you need the query to be idempotent (safe to re-run) or one-time
- For recurring queries, mention if it should be parameterized for date ranges
